# php-lsp

PHP language server (Intelephense) for Claude Code, providing code intelligence and diagnostics.

With the plugin enabled and `intelephense` on your `PATH`, Claude Code can use go-to-definition, find references, hover information, and diagnostics in PHP files.

## Supported Extensions
`.php`

## Installation

Install Intelephense globally via npm:

```bash
npm install -g intelephense
```

Or with yarn:

```bash
yarn global add intelephense
```

## More Information
- [Intelephense Website](https://intelephense.com/)
- [Intelephense on npm](https://www.npmjs.com/package/intelephense)
